# merchant-agent/core (package `merchant_agent`)

Everything the merchant agent's three paths agree on. The turn loops live in
`../runtime-messages-api/` and `../runtime-agent-sdk/`; the hosted path's server is in
`../managed-agents/`. A deployment implements `MerchantBackend` and constructs a
`MerchantAgentConfig`; the rest is consumed as is. [`docs/backends.md`](../../docs/backends.md) covers listings with
variants and what to return for a figure the platform cannot supply.

| Module | Holds |
|---|---|
| `types.py` | Listings (a family's `options`, its `variants` with `option_values` and `variant_of`), snapshots and series (a figure the store cannot supply is `None` with a `note`), `DataLimitation`, alerts, issues, pricing context, campaigns, drafts, `StagedChange`, `MerchantSessionContext`, `MerchantSessionState` |
| `backend.py` | `MerchantBackend`: 8 reads, 5 `stage_*` methods, and `get_pending_changes`, `apply_change`, `discard_change`; optional `execute_analysis_query`, `get_analysis_schema`, `get_merchant_context` |
| `config.py` | `MerchantAgentConfig`: analysis settings and budgets, the `enable_*` system switches, guardrail limits, approval, `stage_shows_preview`, grounding lexicons |
| `prompt.py` | `build_static_system` (cached) and `build_dynamic_context` (fenced, per request) |
| `tools/registry.py` | The tool contracts, in a fixed order; `run_analysis` is added when `enable_analysis` is set |
| `tools/presentation.py` | Payload schemas for the three built-in presentation tools (chips are in `commerce_common`) |
| `enrichment.py` | Metric picks resolved to session values, digest items joined to records, the preview built from the staged record; partial payloads while streaming |
| `changes.py` | `check_guardrails`, run at staging and again at apply, and the in-memory `ChangeLedger` |
| `gates.py` | Listing and campaign provenance, the options hold (a family listing is priced and restocked per variant), the apply and discard gates, the staging reminder's text |
| `grounding.py` | The metrics and queue grounding rules and the `change_requested` detector, for the earlier models |
| `serialization.py` | Tool-result payloads: search header, listing record with variant rows, pricing context, alerts |
| `analysis.py` | The `run_analysis` contract: the delegate's prompt and tools, `check_analysis_sql`, `cap_analysis_table`, the metrics payload derived from an `AnalysisResult` |
| `fencing.py`, `memory.py` | The `merchant_data` fence and the extraction prompt |
| `executor.py` | `MerchantToolExecutor`: one handler per tool over the shared frame; subclassed and passed on as `executor_class`; `build_memory` |

Tests: `pytest merchant-agent/core/tests`.
